---
name: investigation-memo
description: >
  Draft or update the privileged investigation memo from the investigation log.
  Use when an investigation is far enough along to write the first memo cut, or
  when new data has been added and the existing draft needs updating.
argument-hint: "[matter name]"
---

# /investigation-memo

Drafts the first cut of the privileged investigation memo from the log,
or updates an existing draft when new data has been added.

## Instructions

1. Load the `internal-investigation` reference skill and run Mode 4 (Draft or update memo).
2. If drafting for the first time, warn if high-priority sources are still
   open on the checklist.
3. If updating, show what changed before rewriting.
4. All output is marked PRIVILEGED AND CONFIDENTIAL — ATTORNEY WORK PRODUCT.

## Examples

```
/employment-legal:investigation-memo [matter name]
```

```
/employment-legal:investigation-memo [matter name]
(updates existing memo if one exists)
```

> Detailed memo structure, credibility-assessment framework, and update rules
> live in the `internal-investigation` reference skill — load it before doing
> substantive work.
