---
name: investigation-open
description: >
  Open a new internal investigation matter — runs intake, generates the sources
  checklist, and creates the persistent investigation log. Use when a complaint
  or allegation comes in and the attorney needs to stand up a privileged
  investigation workspace.
argument-hint: "[brief description of the allegation]"
---

# /investigation-open

Opens a new investigation matter — runs intake, generates the sources
checklist, and creates the persistent investigation log.

## Instructions

1. Load `~/.claude/plugins/config/claude-for-legal/employment-legal/CLAUDE.md`.
2. Load the `internal-investigation` reference skill and run Mode 1 (Open).
3. If a matter with the same slug already exists, warn before overwriting.

## Examples

```
/employment-legal:investigation-open
Harassment complaint filed against a manager in the Austin office.
```

```
/employment-legal:investigation-open
(skill will ask for details)
```

> Detailed intake, privilege-formation requirements, sources checklist, and log
> templates live in the `internal-investigation` reference skill — load it
> before doing substantive work.
