---
name: matter-workspace
description: >
  Manage matter workspaces — new, list, switch, close, or detach (practice-
  level). Creates, lists, switches, closes, and detaches the active matter so
  context from one client engagement never leaks into another. Use when a
  multi-client practitioner says "new matter", "switch matter", "list my
  matters", "close this matter", or needs to manage which matter is active.
argument-hint: "<new | list | switch | close | none> [slug]"
---

# /matter-workspace

Practitioners work across multiple clients and matters. A matter workspace keeps one client or engagement's context separate from every other. This skill manages those workspaces.

## Subcommands

- `/employment-legal:matter-workspace new <slug>` — create a new matter workspace, run a short intake, write `matter.md`
- `/employment-legal:matter-workspace list` — list matters with status and active flag
- `/employment-legal:matter-workspace switch <slug>` — set the active matter
- `/employment-legal:matter-workspace close <slug>` — archive a matter (move to `~/.claude/plugins/config/claude-for-legal/employment-legal/matters/_archived/`, never delete)
- `/employment-legal:matter-workspace none` — detach from any active matter, work at practice-level only

## Instructions

1. Read `~/.claude/plugins/config/claude-for-legal/employment-legal/CLAUDE.md` — confirm the `## Matter workspaces` section is populated. If `Enabled` is `✗`, tell the user: "Matter workspaces are off — you're configured as an in-house practice with one client, so the plugin works from practice-level context automatically. If you actually work across multiple clients, re-run `/employment-legal:cold-start-interview --redo` and select a private-practice setting. Otherwise, you don't need `/matter-workspace` at all." Don't error — the disabled state is the expected one for in-house users.
2. Use the subcommand logic below.
3. Dispatch on the first token of `$ARGUMENTS`:
   - `new` → run the intake interview, write `~/.claude/plugins/config/claude-for-legal/employment-legal/matters/<slug>/matter.md`, seed `history.md` and `notes.md`.
   - `list` → enumerate `~/.claude/plugins/config/claude-for-legal/employment-legal/matters/*/matter.md`, print a table, mark the active matter.
   - `switch` → update the `Active matter:` line in the practice-level CLAUDE.md.
   - `close` → move `~/.claude/plugins/config/claude-for-legal/employment-legal/matters/<slug>/` to `~/.claude/plugins/config/claude-for-legal/employment-legal/matters/_archived/<slug>/`, log the close date in `history.md`.
   - `none` → set `Active matter:` to `none — practice-level context only`.
4. Show the user what changed and confirm before writing.

## Notes

- The skill never reads across matters unless `Cross-matter context` is `on` in the practice-level CLAUDE.md.
- Archiving is not deletion — closed matters remain readable for retention/conflicts purposes.
- Slugs are lowercase with hyphens. If a slug is reused across archived and active, the archived one is preserved under `_archived/<slug>/`.

---

## Reference

Multi-client practitioners (private practice — solo, small firm, large firm) work across many matters. Context from one must not leak into another. This skill is the thin file-management layer that makes that true.

**Default state is off.** In-house users never see this — they run at practice-level only. Matter workspaces turn on at cold-start for private-practice users, or by editing `## Matter workspaces` in the practice-level CLAUDE.md. If `Enabled` is `✗`, this skill does not run; instead it explains the disabled state and suggests `/employment-legal:cold-start-interview --redo` for users who actually need matter isolation.

## Storage layout

All matter data lives under:

```
~/.claude/plugins/config/claude-for-legal/employment-legal/
├── CLAUDE.md                       # practice-level practice profile
└── matters/
    ├── <slug>/
    │   ├── matter.md               # client, counterparty, matter type, key facts, overrides
    │   ├── history.md              # dated log of events, decisions, drafts, reviews
    │   ├── notes.md                # free-form working notes
    │   └── outputs/                # skill outputs for this matter (optional subfolder)
    └── _archived/
        └── <slug>/                 # closed matters — readable but not active
```

Slugs are lowercase with hyphens. Examples: `acme-msa-2026`, `zenith-renewal`, `vendor-xyz-nda`.

## Active matter is in the practice CLAUDE.md

The `Active matter:` line under `## Matter workspaces` in the practice-level CLAUDE.md is the single source of truth. Switching a matter edits that line. No separate state file.

## Subcommand logic

### `new <slug>`

1. Confirm slug is not already present in `matters/<slug>/` or `matters/_archived/<slug>/`. If reused, ask the user to pick a different slug.
2. Run the intake interview:
   - **Client** (the party we represent, or the internal business unit if in-house)
   - **Counterparty** (the other side — may be multiple)
   - **Matter type** (read the plugin's practice profile for typical categories; for employment-legal: hire | termination | investigation | leave | accommodation | classification | country expansion | policy project | other)
   - **Confidentiality level** (standard | heightened | clean-team — heightened prompts extra care in cross-matter settings)
   - **Key facts** (2–5 sentences: what this matter is about, who the stakeholders are, what's at stake)
   - **Matter-specific overrides to the practice playbook** (e.g., "client requires 24-month LoL cap not 12", "counterparty is a strategic partner — relationship-preserving tone")
   - **Related matters** (slugs of any connected matters)
3. Write `matters/<slug>/matter.md` using the template below.
4. Seed `matters/<slug>/history.md` with a single "Opened" entry.
5. Create an empty `matters/<slug>/notes.md`.
6. Do **not** auto-switch to the new matter. Ask: "Want to switch to `<slug>` now? (`/employment-legal:matter-workspace switch <slug>`)"

### `list`

Enumerate `matters/*/matter.md`. Read each file's front-matter or first few lines to extract status. Print a table:

| Slug | Client | Matter type | Status | Opened | Active |
|---|---|---|---|---|---|

Mark the currently-active matter with `*`. Include `_archived/*` under a separate "Archived" heading if any exist.

### `switch <slug>`

1. Confirm `matters/<slug>/matter.md` exists. If not, offer `/employment-legal:matter-workspace new <slug>`.
2. Edit the `Active matter:` line in the practice-level CLAUDE.md to `Active matter: <slug>`.
3. Show the user the matter.md summary so they can confirm they're on the right matter.

### `close <slug>`

1. Confirm `matters/<slug>/` exists.
2. Append a "Closed" entry to `matters/<slug>/history.md` with today's date.
3. Move `matters/<slug>/` → `matters/_archived/<slug>/`.
4. If the closed matter was the active matter, set `Active matter:` to `none — practice-level context only`.

### `none`

Set `Active matter:` in the practice-level CLAUDE.md to `none — practice-level context only`. Confirm with the user.

## `matter.md` template

```markdown
[WORK-PRODUCT HEADER — per plugin config ## Outputs — differs by role; see `## Who's using this` in the practice-level CLAUDE.md]

# Matter: [Client] — [short description]

**Slug:** [slug]
**Opened:** [YYYY-MM-DD]
**Status:** active
**Confidentiality:** [standard / heightened / clean-team]

---

## Parties

**Client:** [name]
**Counterparty:** [name(s)]

## Matter type

[vendor MSA | customer agreement | NDA | SaaS subscription | amendment | renewal | other — with one-line rationale]

## Key facts

[2–5 sentences. What this matter is about. Who the stakeholders are. What's at stake. What makes it different from the default playbook.]

## Matter-specific overrides

*Any deviation from the practice-level playbook that applies to this matter and only this matter.*

- [e.g., "LoL cap: client requires 24 months, not house standard 12."]
- [e.g., "Tone: relationship-preserving — counterparty is a strategic partner."]
- [e.g., "Governing law: must be English law, not Delaware."]

## Related matters

- [slug — one line why related]

## Notes on confidentiality

[If heightened or clean-team, describe why. Who may see matter files. Whether cross-matter context is permissible even if globally on.]
```

## `history.md` seed

```markdown
# History: [Client] — [short description]

Append-only event log. Most recent at top.

---

## [YYYY-MM-DD] — Matter opened

Intake completed. Slug: `[slug]`. Status: active.
[Any initial context worth preserving beyond matter.md — e.g., "Opened in response to inbound MSA draft from [counterparty]."]
```

## Cross-matter context

The practice-level CLAUDE.md has a `Cross-matter context:` flag. When it's `off` (the default), a skill working in matter A **never reads** files in `matters/B/` for any other `B`. Period. This is the confidentiality guarantee the setting exists to provide.

When it's `on`, a skill may read files across matter folders only when the user explicitly asks it to (e.g., "compare our position on liability caps across the last five vendor matters"). Even when `on`, the default is to load only the active matter unless the user asks for a cross-matter view.

## What this skill does not do

- **Run a conflicts check.** Conflicts are the practitioner's/firm's job; the intake captures what the user declares.
- **Enforce retention.** Closing archives a matter; it does not delete. Retention policy is out of scope.
- **Auto-route outputs.** The substantive skill decides where to write; this skill tells it *which folder* is active, not what to put in it.
- **Decide whether cross-matter is appropriate.** It reads the flag and obeys.
